# Computer and Browser Use with Claude

> [!CAUTION]
> **This is a reference implementation for instructional purposes only.**
>
> Running this agent outside of a virtual machine is **strongly discouraged**.
> The agent has full control of your mouse, keyboard, and screen. There are
> **no safeguards** against it taking screenshots that contain sensitive
> information and uploading them to the API, deleting or overwriting important
> data, or opening and operating any application on your machine.
>
> Run it inside a disposable macOS VM. [UTM](https://mac.getutm.app/) and
> [Parallels](https://www.parallels.com/) both support macOS guests; we use
> these tools internally for this purpose but are not affiliated with either
> project or company in any way and do not endorse them over alternatives.
>
> If you want computer-use functionality with built-in safeguards and
> user-in-the-loop controls rather than a teaching scaffold, use
> [**Cowork**](https://claude.ai/downloads).

This repository is a **reference implementation**: it is meant to be read,
understood, and modified for your own use case rather than imported as a
library or treated as a production-ready SDK. It pairs with the companion
[computer-use best-practices guide](https://claude.com/blog/best-practices-for-computer-and-browser-use-with-claude),
and the two are intended to be read side by side.

It targets **macOS only**. Key handling, the `pyautogui` backend, and
`sandbox-exec` are all Mac-specific; a containerized or Linux variant is
out of scope here. If you want a minimal containerized starting point
instead, see the [Computer Use Demo](../computer-use-demo) (Docker + X11
desktop) or the [Browser Use Demo](../browser-use-demo) (Docker +
Playwright, browser-only) elsewhere in this repository.

A focused, pedagogical demo of Claude computer-use on **macOS**, running
**locally** (no Docker), with:

- Explicitly defined tools: every computer-use and browser-use tool the model
  sees is fully specified in `computer_use/tools/`, so you can read the exact
  name, description, and JSON schema that go into the API call.
- Correct screenshot sizing: `computer_use/image.py` ports the API's
  reference resize so the model sees exactly the pixels you send and click
  coordinates stay accurate.
- Batch tools: `computer_batch` / `browser_batch` let the model chain
  predictable actions in one turn. Batching can meaningfully reduce latency
  and cost on workloads where the model can confidently plan several steps
  ahead; the demo nudges toward it via the `BATCH_REMINDER` appended after a
  lone single-action call.
- Sandboxed `bash` / `python` via `sandbox-exec` (profile in `sandbox/`).
- Trajectory recording (`runs/…`) and a Streamlit viewer.
- A FastAPI debug panel for exercising tools by hand.

> [!TIP]
> **Quickstart**
>
> Using [Claude Code](https://claude.ai/code)? Open this folder in it and run
> **`/first-run`** for a guided walkthrough.
>
> Otherwise, the three commands you need are:
>
> ```bash
> python -m pip install -r requirements.txt && python -m playwright install chromium
> echo "ANTHROPIC_API_KEY=<YOUR API KEY HERE>" > .env
> python -m computer_use "open TextEdit and type hello world"
> ```
>
> This task will move your real mouse and keyboard; read the
> [caution block](#computer-and-browser-use-with-claude) at the top of this
> file before running it. See [Installation](#installation) for the full setup
> (including the Python 3.11+ requirement).

## Installation

Requires **Python 3.11+**. The `python3` that ships with macOS is 3.9 and
will not work; install a newer interpreter first (for example
`brew install python@3.13`, or the installer from
[python.org](https://www.python.org/downloads/)) and use that to create the
virtual environment below.

```bash
# Replace `python3.13` with whatever 3.11+ interpreter you installed.
python3.13 -m venv .venv
source .venv/bin/activate

python -m pip install --upgrade pip
python -m pip install -r requirements.txt

# Download a headless Chromium for the `browser` tool (one-time, ~150 MB):
python -m playwright install chromium
```

<details>
<summary>Or with <code>uv</code> (faster)</summary>

```bash
uv sync
uv run playwright install chromium
```

The rest of this README shows plain `python ...` commands; with uv installed
you can prefix any of them with `uv run` instead of activating the venv.
</details>

Grant your terminal **Screen Recording** (for screenshots) and
**Accessibility** (for mouse/keyboard control) in System Settings → Privacy &
Security, then fully quit and reopen the terminal so macOS picks up the
change. The agent's preflight will open these panes for you on the first run;
to jump there yourself:

```bash
open "x-apple.systempreferences:com.apple.preference.security?Privacy_ScreenCapture"
open "x-apple.systempreferences:com.apple.preference.security?Privacy_Accessibility"
```

<p>
  <img src="docs/images/screen-recording-permissions.jpg" alt="Screen &amp; System Audio Recording pane in System Settings" width="49%">
  <img src="docs/images/accessibility-permissions.jpg" alt="Accessibility pane in System Settings" width="49%">
</p>

On macOS 15 (Sequoia) and later you will also see a separate **"bypass the
system private window picker"** dialog the first time the agent takes a
screenshot, and roughly once a month thereafter. This is a macOS-level
reauthorization for legacy screen-capture APIs and is independent of the
toggle above; click **Allow**.

Set your API key by either exporting it or putting it in a `.env` file at the
repo root (copy `.env.example`):

```bash
cp .env.example .env  # then edit .env
# or: export ANTHROPIC_API_KEY=...
```

## Run the agent

```bash
python -m computer_use "open TextEdit and type hello world"
```

A browser-only example (handy when you do not want the agent touching your
desktop; this disables the `computer` tool entirely):

```bash
CU_ENABLE_COMPUTER_USE_TOOLS=false python -m computer_use \
  "Navigate to https://en.wikipedia.org/wiki/Special:Random three times, \
   take a screenshot each time, then summarize what you saw."
```

This starts an interactive session. After printing the safety banner and
checking macOS permissions, the agent enters a loop:

1. The model's response **streams to your terminal live**: thinking in dim
   gray, assistant text in normal weight, and each tool call as a cyan
   `→ computer({"action": "screenshot"})` line.
2. The loop runs the requested tool against your real machine (takes a
   screenshot, moves the mouse, types, launches an app, etc.) and prints the
   result as a yellow `← computer: [image 105KB]` line.
3. A dim `[usage] in=… cache_read=… out=… | cache_eff=…% | 12.3s` line shows
   token counts and prompt-cache efficiency for that turn.
4. Steps 1-3 repeat until the model stops calling tools, at which point you
   get a `you >` prompt for a follow-up message. Press Ctrl-C at any time to
   interrupt the current turn and drop to that prompt; an empty line exits.

<p align="center">
  <img src="docs/images/hello-world-example.jpg" alt="Terminal output of the agent running the TextEdit hello-world task" width="800">
</p>

Everything the agent sends or receives is also written to
`runs/<timestamp>/` as a JSONL transcript plus the JPEG screenshots, so you
can replay it later in the viewer.

Useful flags: `--model {claude-haiku-4-5,claude-sonnet-4-6,claude-opus-4-6,claude-opus-4-7}`,
`--thinking {off,low,medium,high,max}`, `--max-iters N`, `--skip-preflight`.

## View a trajectory

```bash
python -m streamlit run dev_ui/trajectory_viewer/app.py
```

Opens a browser tab with every run listed in the sidebar (newest first). The
main pane renders the selected run as a chat transcript: user messages,
assistant thinking (collapsible), assistant text, each tool call as a code
block, and each tool result as an expanded panel with its text output and
screenshot inline. This is the easiest way to inspect what the model actually
saw and decided after the fact.

<p align="center">
  <img src="docs/images/trajectory-viewer.jpg" alt="Trajectory viewer rendering the hello-world run" width="700">
</p>

## Localization demo

```bash
python -m uvicorn dev_ui.localization_demo.server:app --reload --port 8001
# open http://127.0.0.1:8001
```

A minimal starter for click-style localization, intended to make the
resize/rescale pipeline concrete. Upload any image, type a description ("the
blue Submit button"), and the server: (1) resizes the image with
`target_image_size()` so the API will not resize it again, (2) sends it with a
single `point_at` tool and `tool_choice` forcing, (3) takes the model's
`(x, y)` (which is in the *resized* image's coordinate space), and (4) scales
it back to your original with `x * orig_w / sent_w`. The page shows both
images side by side with a marker on each so you can see the two coordinate
spaces. The whole flow is ~100 lines in `dev_ui/localization_demo/server.py`.

<p align="center">
  <img src="docs/images/localization-demo.jpg" alt="Localization demo locating the Chrome icon in an uploaded screenshot" width="700">
</p>

## Tool panel

```bash
python -m uvicorn dev_ui.tool_panel.server:app --reload
# open http://127.0.0.1:8000
```

A single page for exercising tools by hand without the model in the loop.
Each tool gets a form auto-generated from its `input_schema`; fill in the
fields, set a countdown delay (so you have time to switch focus to the target
window before the action fires), and hit Run. The result pane shows the
returned JSON and any screenshot inline. Clicking on a screenshot fills the
nearest `coordinate` field with the image-pixel position you clicked and
displays the corresponding screen-pixel position, which is the fastest way to
sanity-check coordinate scaling. A red banner appears if Screen Recording or
Accessibility permissions are missing.

<p align="center">
  <img src="docs/images/tool-panel.jpg" alt="Tool panel with per-tool forms on the left and a screenshot result on the right" width="700">
</p>

## Configuration

All tunable knobs live on the `Config` dataclass in `constants.py`. The active
instance is `constants.cfg`; the rest of the codebase reads `cfg.<field>` so
there is one source of truth. You can override any field without editing the
file (later wins):

1. **TOML file**: copy `config.example.toml`, set the fields you want, and
   point `CU_CONFIG` at it.
2. **Per-field env vars**: `CU_<FIELD_NAME>=value`. These layer on top of the
   TOML file.

Both can go in `.env` or your shell. Examples:

```bash
# one-off: turn off browser tools and bump JPEG quality
CU_ENABLE_BROWSER_USE_TOOLS=false CU_JPEG_QUALITY=85 \
  python -m computer_use "open Notes and type hello"

# pin a viewport via env var (string is coerced to a tuple)
CU_BROWSER_VIEWPORT=1280x720 python -m computer_use "..."

# or keep a config.toml and point at it from .env
#   .env:      CU_CONFIG=config.toml
#   config.toml:
#     enable_advisor_tool = true
#     image_prune_strategy = "none"
#     extra_models = ["some-beta-model"]
```

String values are coerced to the declared field type (`"true"`→`True`,
`"80"`→`80`, `"1280x720"`→`(1280, 720)`, `"none"`→`None` for optional ints).

### Feature toggles at a glance

| Field | Default | What it does |
|---|---|---|
| `enable_computer_use_tools` | `true` | `computer`, `computer_batch`, `open_application` (pyautogui screen control). At least one of this or browser must be on. |
| `enable_browser_use_tools` | `true` | `browser`, `browser_batch` (headless Playwright). |
| `enable_editor_tool` | `true` | `editor` (view/create/str_replace/insert) confined to the per-run scratch dir; bash/python share the same workspace. Also adds the TODO.md guidance to the system prompt. |
| `enable_advisor_tool` | `false` | Server-side advisor: the executor model can consult `advisor_model` (Opus by default) mid-generation. See [Advisor tool](#advisor-tool-experimental). |
| `enable_autocompaction` | `true` | Server-side `compact_20260112`: when input tokens cross `autocompaction_trigger_tokens`, the server summarizes older context. Only applied on supported models (Sonnet/Opus). |
| `image_prune_strategy` | `"interval"` | `"none"` keeps every screenshot; `"simple"` keeps the last N (cache-hostile); `"interval"` keeps the prefix stable for `image_prune_interval` turns. See the next section. |
| `print_usage` | `true` | Per-turn `[usage]` line with token counts and cache efficiency. |
| `extra_models` | `()` | Additional model IDs accepted by `--model` (older or beta models not in the built-in enum). |

Everything else on `Config` is a numeric tunable (retry counts, JPEG quality,
viewport size, advisor caps, etc.); see the comments on each field in
`constants.py`.

## Explicit tools vs. the hosted `computer` tool

By default this demo defines every tool explicitly: the `computer` tool's
name, description, and JSON schema are all in
`computer_use/tools/computer.py`, so you can read and edit exactly what the
model sees without any server-side defaults in the way. That is the point of a
reference implementation.

The trade-off is safety classifier coverage. The API runs computer-use-specific
safety classifiers (including prompt-injection detection on screenshot
content) **only** when the request declares the Anthropic-defined computer
tool. With the explicit schema, your request is on the generic safety path and
you must rely on your own prompt-injection mitigations (the system prompt's
instructions, the VM isolation recommended at the top of this README, and your
own monitoring).

If you want those classifiers without giving up the rest of the demo, set
`cfg.use_hosted_computer_tool = True` (or `CU_USE_HOSTED_COMPUTER_TOOL=true`).
Only the `computer` tool's *declaration* changes; `computer_batch`, `browser`,
`bash`, and the rest stay explicit, and every tool still executes here.

On the first-party API the hosted declaration is the computer **toolset**,
`{"type": "computer_toolset_20260801"}` — a single nameless entry that
declares one member tool per action, with no beta header and no display size
(coordinates are in screenshot pixels either way, and the screenshots you send
establish that frame). Three things about the toolset are worth knowing when
you write your own loop, and this repo's `loop.py` shows each:

- **Member calls are ordinary `tool_use` blocks named after the action**
  (`left_click`, `zoom`, …) with `toolset_name: "computer"` and no `action`
  field in the input. `ToolCollection.run` routes on `(toolset_name, name)`
  and folds the name back into `action`, so the explicit `ComputerTool` serves
  both declarations. Every member — including `zoom`, which the toolset
  enables by default — is implemented there.
- **A turn may carry several member calls.** They run sequentially in block
  order; after the first failure the rest are answered with
  `is_error: true` and the contract's `"Not executed: …"` text rather than run,
  since each later action assumed the earlier one worked. (This is the batching
  `computer_batch` provides for the explicit tool, done natively.)
- **Each member's `tool_result` must carry the same `toolset_name`** as its
  `tool_use`; results for ordinary tools must not. `_tool_result_block` stamps
  it, including on the `[interrupted by user]` results a Ctrl-C fills in.

Vertex and Bedrock do not serve the toolset yet, so with those providers hosted
mode falls back to the dated `computer_20250124` tool plus its beta header
(`Config.hosted_computer` picks); the model then calls it as `name: "computer"`
with `input.action`, which is the explicit tool's own shape.

## Providers

`cfg.provider` selects the API surface: `"anthropic"` (default, first-party),
`"vertex"` (Google Cloud, via `AnthropicVertex`), or `"bedrock"` (AWS, via
`AnthropicBedrock`). See `.env.example` for the credentials each one expects.
Vertex and Bedrock also need the SDK's optional dependencies, which
`requirements.txt` does not include: `pip install "anthropic[vertex]"` or
`pip install "anthropic[bedrock]"`.

Vertex and Bedrock impose a request-body size cap that the first-party API
does not. The demo enforces a conservative threshold (18 MB on Vertex, 11 MB
on Bedrock) inside the image pruner: if the serialized message list exceeds
the cap, it force-prunes to `cfg.image_prune_min` images and resets the
interval cycle so subsequent turns start small.

The advisor tool and server-side autocompaction are first-party-only beta
features. Enabling either with `provider != "anthropic"` raises a `ValueError`
at startup that names the conflicting setting; set it to `False` (or switch
provider) to proceed.

## Effective caching and context pruning

A computer-use trajectory accumulates a screenshot on almost every turn, and
each screenshot is roughly 1,500 input tokens. After 30 turns the image
history alone is ~45k tokens that you re-send (and pay for) on every API
call. Two mechanisms in this repo keep that under control:

**Prompt caching.** `loop.py` puts a `cache_control: {"type": "ephemeral"}`
breakpoint on the system prompt and another on the final tool-result block of
the most recent user turn. On the next call the API can serve everything up
to that breakpoint from cache (~10% of the input-token price and noticeably
lower latency). The `[usage]` line printed each turn shows `cache_read` vs
`in` so you can watch the hit rate.

**Image pruning.** Prompt caching only helps if the *prefix* of the request
is byte-identical between calls. The naive way to bound screenshot history
("keep the last N images, replace older ones with a placeholder") changes
which image gets replaced on every single turn once you exceed N, so the
prefix changes every turn and the cache misses every turn.

`cfg.image_prune_strategy = "interval"` (the default, see
`computer_use/formatters.py`) avoids this by letting the kept-image count
*step* from `cfg.image_prune_min` up to
`cfg.image_prune_min + cfg.image_prune_interval - 1` and then drop back. For
`cfg.image_prune_interval` consecutive turns the *same* old images map to the
*same* placeholder text, the prefix stays identical, and the cache keeps
hitting. You pay for one cache write every `cfg.image_prune_interval` turns
instead of one every turn. Set the strategy to
`"none"` to disable pruning entirely, or `"simple"` to see the cache-hostile
behaviour for comparison.

### Pruning vs. server-side context summarization

`cfg.enable_autocompaction` turns on the API's server-side context-management
edit: once total input tokens cross `cfg.autocompaction_trigger_tokens`, the
server runs a separate sub-call that condenses the conversation so far into a
short summary block, and the client drops everything before that block on the
next turn. Pruning and summarization both bound context size, but they trade
off differently:

- **Summarization is the more expensive event.** It is a full extra API turn
  (the entire conversation goes in, a multi-paragraph summary comes out) and
  the next turn starts with a cold cache because the prefix is brand new. By
  comparison, an interval-prune rollover only re-processes the suffix that
  changed and produces no output tokens. Pruning will be much faster and cheaper
  in the short run but may end up being more expensive in the long run (across many
  future turns) image pruning will never delete user/assistant messages and these
  can accumulate over time.
- **Summarization preserves more information.** A summary keeps a textual
  account of what happened; pruning just deletes old screenshots outright.
  That is why `cfg.image_prune_min` matters: keep it high enough that the
  model still has the visual context it needs after a rollover.
- **Pruning is only worth it if it actually prevents a summarization.** Since
  cache reads are roughly an order of magnitude cheaper than uncached input,
  carrying an already-cached screenshot for another turn costs almost nothing,
  while dropping it forces a re-cache of everything that sat after it. The
  saving from dropping an image only pays back the invalidation after that
  image would otherwise have been read on the order of ten more times. On
  short, screenshot-light tasks that never approach the summarization trigger,
  the cheapest setting is therefore "do not prune at all": you pay the small
  cache-read cost of the extra images and avoid both kinds of disruption.
- **Pruning wins on long, screenshot-heavy tasks.** When images alone would
  push you over the trigger, one inexpensive rollover every
  `cfg.image_prune_interval` images is much cheaper than letting the
  conversation hit summarization. That is also where latency diverges most:
  the summarization sub-call's output tokens are slow to generate, so a
  rollover is dramatically faster than a summarization even when their dollar
  costs are close.

The defaults (`image_prune_min=3`, `image_prune_interval=40`,
`autocompaction_trigger_tokens=150_000`) are tuned so that screenshot-heavy
runs prune before they ever reach the summarization trigger, while
screenshot-light runs do neither. If your workload is consistently short, set
`image_prune_strategy="none"` and let summarization act as a rare safety net;
if it is consistently long and visual, lower `image_prune_interval` and keep
summarization for the text that pruning cannot remove.

## Advisor tool (Experimental)

This is not a general recommendation; try it on your own
workload to see whether the quality gain justifies the extra cost and latency.
Set `enable_advisor_tool = true` (via `CU_ENABLE_ADVISOR_TOOL=true` or your
`config.toml`) to let the executor model consult a more capable advisor model
(Opus by default) for strategic guidance mid-generation. This is the one tool
in this repo that is **not** defined in `computer_use/tools/`: it runs
entirely on Anthropic's side and there is no client-side `execute()`. The
loop declares it in the `tools` array, appends an advisor-usage section to
the system prompt (timing guidance plus how to weigh the advice), renders the
advice in dim text when it arrives, and round-trips the result blocks on
subsequent turns. Every `cfg.advisor_reminder_interval` turns without an
advisor call, a short reminder is appended to a tool result.

Related config fields: `advisor_model`, `advisor_max_uses` (per-request cap),
`advisor_max_conversation_uses` (after which the loop drops the advisor and
strips its result blocks from history, since the API rejects orphaned
results), `advisor_caching` (advisor-side prompt caching; breaks even at
roughly three advisor calls per conversation, so the `"5m"` default suits an
agent loop), and `advisor_reminder_interval`. The per-turn `[usage]` line
gains one extra row per advisor call showing the advisor model's tokens,
which are billed separately from the executor's.

## Tests

```bash
python -m pytest
```

## Layout

```
constants.py            Config dataclass + cfg instance, prompts, derived sets
config.example.toml     template for CU_CONFIG overrides
computer_use/
  __main__.py           CLI entrypoint, build_tools(), build_system_prompt()
  loop.py               streaming sampling loop, retry, advisor/compaction wiring
  image.py              target_image_size + JPEG encode + size sanity check
  formatters.py         cache-aware screenshot pruning (interval/simple)
  render.py             terminal output (turn headers, deltas, usage, banners)
  preflight.py          macOS Screen Recording / Accessibility permission check
  trajectory.py         on-disk transcript + images + per-run scratch dir
  tools/
    base.py             Tool ABC + ToolCollection
    result.py           ToolResult + image/document content-block helpers
    computer.py         pyautogui screen control (incl. zoom, key aliasing)
    browser.py          playwright headless chromium
    batch.py            computer_batch / browser_batch
    editor.py           view/create/str_replace/insert in scratch dir
    shell.py            sandboxed bash + python with output cap
    open_app.py         `open -a ...`
sandbox/default.sb      sandbox-exec profile
dev_ui/
  assets/anthropic.css  shared design tokens for all dev UIs below
  trajectory_viewer/    streamlit transcript viewer
  tool_panel/           FastAPI tool-tester (per-tool forms, click-to-coord)
  localization_demo/    label-localization demo (resize/rescale round-trip)
```
